---
title: Delete File
url: https://platform.claude.com/docs/en/api/files/delete
---

# Delete File

**DELETE** `/v1/files/{file_id}`

Delete File

## Path parameters

- `file_id: string`

  ID of the File.

## Headers

- `"anthropic-version": optional string`

  The version of the Claude API you want to use.

  Read more about versioning and our version history [here](https://platform.claude.com/docs/en/api/versioning?sdk=http).

- `"anthropic-workspace-id": optional string`

  Optional header to select the Workspace for this request. The value is a Workspace ID (for example, `wrkspc_011CZkZaBF1tNoB5wlCeusgy`).

  Only needed for credentials that can act on more than one Workspace. A credential that belongs to a specific Workspace may omit it; if sent, it must match that Workspace.

## Returns

- `DeletedFile object`

  - `type: optional "file_deleted"`

    Deleted object type.

    For file deletion, this is always `"file_deleted"`.

    default: file_deleted

  - `id: string`

    ID of the deleted file.

## Errors

Any method can also return the general [HTTP errors](https://platform.claude.com/docs/en/api/errors?sdk=http).

Each code below is the value of `error.details.error_code` in the response body.

- `claude_code_key_creator_not_member` (HTTP status 400)

  The API key belongs to the Claude Code workspace, and the user who created it is no longer a member of the organization or of that workspace.

- `cmek_key_disabled` (HTTP status 400)

  The workspace's customer-managed encryption key is disabled or revoked. Re-enable the key, then retry.

- `cmek_key_network_blocked` (HTTP status 400)

  The key management service's network access controls blocked the request to the workspace's customer-managed encryption key. The key itself may be healthy.

- `organization_on_hold` (HTTP status 400)

  Anthropic has disabled the organization for trust and safety reasons. An organization disabled for any other reason, such as billing, does not get this code. `appeal_url`, when present, is where the organization can appeal.

## Example

```bash
curl https://api.anthropic.com/v1/files/$FILE_ID \
    -X DELETE \
    -H 'anthropic-version: 2026-10-21' \
    -H "Authorization: Bearer $ANTHROPIC_API_KEY"
```

### Response (200)

```json
{
  "id": "file_011CNha8iCJcU1wXNR6q4V8w",
  "type": "file_deleted"
}
```

## Example (Claude Platform on AWS)

```bash
curl https://aws-external-anthropic.$AWS_REGION.api.aws/v1/files/$FILE_ID \
    -X DELETE \
    -H 'anthropic-version: 2026-10-21' \
    --aws-sigv4 "aws:amz:$AWS_REGION:aws-external-anthropic" \
    --user "$AWS_ACCESS_KEY_ID:$AWS_SECRET_ACCESS_KEY" \
    -H "x-amz-security-token: $AWS_SESSION_TOKEN" \
    -H "anthropic-workspace-id: $ANTHROPIC_AWS_WORKSPACE_ID"
```

## Example (Google Cloud, Anthropic managed)

```bash
curl https://claude.googleapis.com/v1/projects/$ANTHROPIC_GOOGLE_CLOUD_PROJECT/locations/global/workspaces/$ANTHROPIC_GOOGLE_CLOUD_WORKSPACE_ID/invoke/v1/files/$FILE_ID \
    -X DELETE \
    -H 'anthropic-version: 2026-10-21' \
    -H "Authorization: Bearer $(gcloud auth application-default print-access-token)"
```

## Example (Microsoft Foundry)

```bash
curl https://$ANTHROPIC_FOUNDRY_RESOURCE.services.ai.azure.com/anthropic/v1/files/$FILE_ID \
    -X DELETE \
    -H 'anthropic-version: 2026-10-21' \
    -H "api-key: $ANTHROPIC_FOUNDRY_API_KEY"
```