---
title: Download File
url: https://platform.claude.com/docs/en/api/files/download
---

# Download File

**GET** `/v1/files/{file_id}/content`

Download File

## Path parameters

- `file_id: string`

  ID of the File.

## Headers

- `"anthropic-version": optional string`

  The version of the Claude API you want to use.

  Read more about versioning and our version history [here](https://platform.claude.com/docs/en/api/versioning?sdk=http).

- `"anthropic-workspace-id": optional string`

  Optional header to select the Workspace for this request. The value is a Workspace ID (for example, `wrkspc_011CZkZaBF1tNoB5wlCeusgy`).

  Only needed for credentials that can act on more than one Workspace. A credential that belongs to a specific Workspace may omit it; if sent, it must match that Workspace.

## Errors

Any method can also return the general [HTTP errors](https://platform.claude.com/docs/en/api/errors?sdk=http).

Each code below is the value of `error.details.error_code` in the response body.

- `claude_code_key_creator_not_member` (HTTP status 400)

  The API key belongs to the Claude Code workspace, and the user who created it is no longer a member of the organization or of that workspace.

- `cmek_key_disabled` (HTTP status 400)

  The workspace's customer-managed encryption key is disabled or revoked. Re-enable the key, then retry.

- `cmek_key_network_blocked` (HTTP status 400)

  The key management service's network access controls blocked the request to the workspace's customer-managed encryption key. The key itself may be healthy.

- `file_not_downloadable` (HTTP status 400)

  The file has `downloadable: false`. Only files generated by a tool, such as the code execution tool, can be downloaded.

- `organization_on_hold` (HTTP status 400)

  Anthropic has disabled the organization for trust and safety reasons. An organization disabled for any other reason, such as billing, does not get this code. `appeal_url`, when present, is where the organization can appeal.

- `file_expired` (HTTP status 404)

  The file's `expires_at` has passed, so its content is no longer available.

## Example

```bash
curl https://api.anthropic.com/v1/files/$FILE_ID/content \
    -H 'anthropic-version: 2026-10-21' \
    -H "Authorization: Bearer $ANTHROPIC_API_KEY"
```

## Example (Claude Platform on AWS)

```bash
curl https://aws-external-anthropic.$AWS_REGION.api.aws/v1/files/$FILE_ID/content \
    -H 'anthropic-version: 2026-10-21' \
    --aws-sigv4 "aws:amz:$AWS_REGION:aws-external-anthropic" \
    --user "$AWS_ACCESS_KEY_ID:$AWS_SECRET_ACCESS_KEY" \
    -H "x-amz-security-token: $AWS_SESSION_TOKEN" \
    -H "anthropic-workspace-id: $ANTHROPIC_AWS_WORKSPACE_ID"
```

## Example (Google Cloud, Anthropic managed)

```bash
curl https://claude.googleapis.com/v1/projects/$ANTHROPIC_GOOGLE_CLOUD_PROJECT/locations/global/workspaces/$ANTHROPIC_GOOGLE_CLOUD_WORKSPACE_ID/invoke/v1/files/$FILE_ID/content \
    -H 'anthropic-version: 2026-10-21' \
    -H "Authorization: Bearer $(gcloud auth application-default print-access-token)"
```

## Example (Microsoft Foundry)

```bash
curl https://$ANTHROPIC_FOUNDRY_RESOURCE.services.ai.azure.com/anthropic/v1/files/$FILE_ID/content \
    -H 'anthropic-version: 2026-10-21' \
    -H "api-key: $ANTHROPIC_FOUNDRY_API_KEY"
```