---
title: Get File Metadata
url: https://platform.claude.com/docs/en/api/files/retrieve_metadata
---

# Get File Metadata

**GET** `/v1/files/{file_id}`

Get File Metadata

## Path parameters

- `file_id: string`

  ID of the File.

## Headers

- `"anthropic-version": optional string`

  The version of the Claude API you want to use.

  Read more about versioning and our version history [here](https://platform.claude.com/docs/en/api/versioning?sdk=http).

- `"anthropic-workspace-id": optional string`

  Optional header to select the Workspace for this request. The value is a Workspace ID (for example, `wrkspc_011CZkZaBF1tNoB5wlCeusgy`).

  Only needed for credentials that can act on more than one Workspace. A credential that belongs to a specific Workspace may omit it; if sent, it must match that Workspace.

## Returns

- `FileMetadata object`

  - `type: "file"`

    Object type.

    For files, this is always `"file"`.

  - `id: string`

    Unique object identifier.

    The format and length of IDs may change over time.

  - `created_at: string`

    RFC 3339 datetime string representing when the file was created.

    format: date-time

  - `filename: string`

    Original filename of the uploaded file.

    minLength: 1, maxLength: 500

  - `mime_type: string`

    MIME type of the file.

    minLength: 1, maxLength: 255

  - `size_bytes: number`

    Size of the file in bytes.

    minimum: 0

  - `downloadable: optional boolean`

    Whether the file can be downloaded.

    default: false

  - `expires_at: optional string or null`

    RFC 3339 datetime string representing when the file will expire and become unavailable for download. Null if the file does not expire. For files uploaded with `expires_in_seconds`, this is the upload time plus that value.

    format: date-time

## Errors

Any method can also return the general [HTTP errors](https://platform.claude.com/docs/en/api/errors?sdk=http).

Each code below is the value of `error.details.error_code` in the response body.

- `claude_code_key_creator_not_member` (HTTP status 400)

  The API key belongs to the Claude Code workspace, and the user who created it is no longer a member of the organization or of that workspace.

- `cmek_key_disabled` (HTTP status 400)

  The workspace's customer-managed encryption key is disabled or revoked. Re-enable the key, then retry.

- `cmek_key_network_blocked` (HTTP status 400)

  The key management service's network access controls blocked the request to the workspace's customer-managed encryption key. The key itself may be healthy.

- `organization_on_hold` (HTTP status 400)

  Anthropic has disabled the organization for trust and safety reasons. An organization disabled for any other reason, such as billing, does not get this code. `appeal_url`, when present, is where the organization can appeal.

## Example

```bash
curl https://api.anthropic.com/v1/files/$FILE_ID \
    -H 'anthropic-version: 2026-10-21' \
    -H "Authorization: Bearer $ANTHROPIC_API_KEY"
```

### Response (200)

```json
{
  "id": "file_011CNha8iCJcU1wXNR6q4V8w",
  "created_at": "2025-04-15T18:37:24.100435Z",
  "filename": "document.pdf",
  "mime_type": "application/pdf",
  "size_bytes": 102400,
  "type": "file",
  "downloadable": false,
  "expires_at": "2025-05-15T18:37:24.100435Z"
}
```

## Example (Claude Platform on AWS)

```bash
curl https://aws-external-anthropic.$AWS_REGION.api.aws/v1/files/$FILE_ID \
    -H 'anthropic-version: 2026-10-21' \
    --aws-sigv4 "aws:amz:$AWS_REGION:aws-external-anthropic" \
    --user "$AWS_ACCESS_KEY_ID:$AWS_SECRET_ACCESS_KEY" \
    -H "x-amz-security-token: $AWS_SESSION_TOKEN" \
    -H "anthropic-workspace-id: $ANTHROPIC_AWS_WORKSPACE_ID"
```

## Example (Google Cloud, Anthropic managed)

```bash
curl https://claude.googleapis.com/v1/projects/$ANTHROPIC_GOOGLE_CLOUD_PROJECT/locations/global/workspaces/$ANTHROPIC_GOOGLE_CLOUD_WORKSPACE_ID/invoke/v1/files/$FILE_ID \
    -H 'anthropic-version: 2026-10-21' \
    -H "Authorization: Bearer $(gcloud auth application-default print-access-token)"
```

## Example (Microsoft Foundry)

```bash
curl https://$ANTHROPIC_FOUNDRY_RESOURCE.services.ai.azure.com/anthropic/v1/files/$FILE_ID \
    -H 'anthropic-version: 2026-10-21' \
    -H "api-key: $ANTHROPIC_FOUNDRY_API_KEY"
```