---
title: List Files
url: https://platform.claude.com/docs/en/api/files/list
---

# List Files

**GET** `/v1/files`

List Files

## Query parameters

- `"ids[]": optional array of string`

  Restrict the result set to Files whose `id` is in this list. At most 100 entries (after de-duplication). Mutually exclusive with `page` and `limit`. When supplied, the response is always a single page (`next_page` is null). IDs that do not resolve to a visible File — including deleted Files — are silently omitted.

- `limit: optional number`

  Number of items to return per page.

  Defaults to `20`. Ranges from `1` to `1000`.

  default: 20, minimum: 1, maximum: 1000

- `page: optional string`

  Opaque page cursor returned in a prior list response's `next_page`. Prefixed `page_`.

## Headers

- `"anthropic-version": optional string`

  The version of the Claude API you want to use.

  Read more about versioning and our version history [here](https://platform.claude.com/docs/en/api/versioning?sdk=http).

- `"anthropic-workspace-id": optional string`

  Optional header to select the Workspace for this request. The value is a Workspace ID (for example, `wrkspc_011CZkZaBF1tNoB5wlCeusgy`).

  Only needed for credentials that can act on more than one Workspace. A credential that belongs to a specific Workspace may omit it; if sent, it must match that Workspace.

## Returns

- `data: array of FileMetadata`

  List of file metadata objects.

  - `type: "file"`

    Object type.

    For files, this is always `"file"`.

  - `id: string`

    Unique object identifier.

    The format and length of IDs may change over time.

  - `created_at: string`

    RFC 3339 datetime string representing when the file was created.

    format: date-time

  - `filename: string`

    Original filename of the uploaded file.

    minLength: 1, maxLength: 500

  - `mime_type: string`

    MIME type of the file.

    minLength: 1, maxLength: 255

  - `size_bytes: number`

    Size of the file in bytes.

    minimum: 0

  - `downloadable: optional boolean`

    Whether the file can be downloaded.

    default: false

  - `expires_at: optional string or null`

    RFC 3339 datetime string representing when the file will expire and become unavailable for download. Null if the file does not expire. For files uploaded with `expires_in_seconds`, this is the upload time plus that value.

    format: date-time

- `next_page: optional string or null`

  Opaque cursor for the next page. Supply as `?page=` to fetch the next page; null when there are no more results.

## Errors

Any method can also return the general [HTTP errors](https://platform.claude.com/docs/en/api/errors?sdk=http).

Each code below is the value of `error.details.error_code` in the response body.

- `claude_code_key_creator_not_member` (HTTP status 400)

  The API key belongs to the Claude Code workspace, and the user who created it is no longer a member of the organization or of that workspace.

- `cmek_key_disabled` (HTTP status 400)

  The workspace's customer-managed encryption key is disabled or revoked. Re-enable the key, then retry.

- `cmek_key_network_blocked` (HTTP status 400)

  The key management service's network access controls blocked the request to the workspace's customer-managed encryption key. The key itself may be healthy.

- `organization_on_hold` (HTTP status 400)

  Anthropic has disabled the organization for trust and safety reasons. An organization disabled for any other reason, such as billing, does not get this code. `appeal_url`, when present, is where the organization can appeal.

## Example

```bash
curl https://api.anthropic.com/v1/files \
    -H 'anthropic-version: 2026-10-21' \
    -H "Authorization: Bearer $ANTHROPIC_API_KEY"
```

### Response (200)

```json
{
  "data": [
    {
      "id": "file_011CNha8iCJcU1wXNR6q4V8w",
      "created_at": "2025-04-15T18:37:24.100435Z",
      "filename": "document.pdf",
      "mime_type": "application/pdf",
      "size_bytes": 102400,
      "type": "file",
      "downloadable": false,
      "expires_at": "2025-05-15T18:37:24.100435Z"
    }
  ],
  "next_page": "next_page"
}
```

## Example (Claude Platform on AWS)

```bash
curl https://aws-external-anthropic.$AWS_REGION.api.aws/v1/files \
    -H 'anthropic-version: 2026-10-21' \
    --aws-sigv4 "aws:amz:$AWS_REGION:aws-external-anthropic" \
    --user "$AWS_ACCESS_KEY_ID:$AWS_SECRET_ACCESS_KEY" \
    -H "x-amz-security-token: $AWS_SESSION_TOKEN" \
    -H "anthropic-workspace-id: $ANTHROPIC_AWS_WORKSPACE_ID"
```

## Example (Google Cloud, Anthropic managed)

```bash
curl https://claude.googleapis.com/v1/projects/$ANTHROPIC_GOOGLE_CLOUD_PROJECT/locations/global/workspaces/$ANTHROPIC_GOOGLE_CLOUD_WORKSPACE_ID/invoke/v1/files \
    -H 'anthropic-version: 2026-10-21' \
    -H "Authorization: Bearer $(gcloud auth application-default print-access-token)"
```

## Example (Microsoft Foundry)

```bash
curl https://$ANTHROPIC_FOUNDRY_RESOURCE.services.ai.azure.com/anthropic/v1/files \
    -H 'anthropic-version: 2026-10-21' \
    -H "api-key: $ANTHROPIC_FOUNDRY_API_KEY"
```