---
title: Upload File
url: https://platform.claude.com/docs/en/api/files/upload
---

# Upload File

**POST** `/v1/files`

Upload File

## Headers

- `"anthropic-version": optional string`

  The version of the Claude API you want to use.

  Read more about versioning and our version history [here](https://platform.claude.com/docs/en/api/versioning?sdk=http).

- `"anthropic-workspace-id": optional string`

  Optional header to select the Workspace for this request. The value is a Workspace ID (for example, `wrkspc_011CZkZaBF1tNoB5wlCeusgy`).

  Only needed for credentials that can act on more than one Workspace. A credential that belongs to a specific Workspace may omit it; if sent, it must match that Workspace.

## Body parameters (form-data)

- `file: file`

  The file to upload. Only the final path component of the part's `filename` is kept; an absent or empty `filename` is replaced with `unnamed` plus the extension for the file's stored `mime_type`, when known.

  format: binary

- `expires_in_seconds: optional number`

  Seconds from upload until the file expires and its bytes become permanently unavailable. Must be between 3600 (one hour) and 7776000 (ninety days).

  minimum: 3600, maximum: 7776000

## Returns

- `FileMetadata object`

  - `type: "file"`

    Object type.

    For files, this is always `"file"`.

  - `id: string`

    Unique object identifier.

    The format and length of IDs may change over time.

  - `created_at: string`

    RFC 3339 datetime string representing when the file was created.

    format: date-time

  - `filename: string`

    Original filename of the uploaded file.

    minLength: 1, maxLength: 500

  - `mime_type: string`

    MIME type of the file.

    minLength: 1, maxLength: 255

  - `size_bytes: number`

    Size of the file in bytes.

    minimum: 0

  - `downloadable: optional boolean`

    Whether the file can be downloaded.

    default: false

  - `expires_at: optional string or null`

    RFC 3339 datetime string representing when the file will expire and become unavailable for download. Null if the file does not expire. For files uploaded with `expires_in_seconds`, this is the upload time plus that value.

    format: date-time

## Errors

Any method can also return the general [HTTP errors](https://platform.claude.com/docs/en/api/errors?sdk=http).

Each code below is the value of `error.details.error_code` in the response body.

- `claude_code_key_creator_not_member` (HTTP status 400)

  The API key belongs to the Claude Code workspace, and the user who created it is no longer a member of the organization or of that workspace.

- `cmek_key_disabled` (HTTP status 400)

  The workspace's customer-managed encryption key is disabled or revoked. Re-enable the key, then retry.

- `cmek_key_network_blocked` (HTTP status 400)

  The key management service's network access controls blocked the request to the workspace's customer-managed encryption key. The key itself may be healthy.

- `organization_on_hold` (HTTP status 400)

  Anthropic has disabled the organization for trust and safety reasons. An organization disabled for any other reason, such as billing, does not get this code. `appeal_url`, when present, is where the organization can appeal.

- `storage_quota_exceeded` (HTTP status 400)

  The organization's file storage quota is exhausted. Delete files to free up space, then retry the upload.

## Example

```bash
curl https://api.anthropic.com/v1/files \
    -H 'Content-Type: multipart/form-data' \
    -H 'anthropic-version: 2026-10-21' \
    -H "Authorization: Bearer $ANTHROPIC_API_KEY" \
    -F 'file=@/path/to/file'
```

### Response (200)

```json
{
  "id": "file_011CNha8iCJcU1wXNR6q4V8w",
  "created_at": "2025-04-15T18:37:24.100435Z",
  "filename": "document.pdf",
  "mime_type": "application/pdf",
  "size_bytes": 102400,
  "type": "file",
  "downloadable": false,
  "expires_at": "2025-05-15T18:37:24.100435Z"
}
```

## Example (Claude Platform on AWS)

```bash
curl https://aws-external-anthropic.$AWS_REGION.api.aws/v1/files \
    -H 'Content-Type: multipart/form-data' \
    -H 'anthropic-version: 2026-10-21' \
    -H "Authorization: Bearer $ANTHROPIC_AWS_API_KEY" \
    -H "anthropic-workspace-id: $ANTHROPIC_AWS_WORKSPACE_ID" \
    -F 'file=@/path/to/file'
```

## Example (Google Cloud, Anthropic managed)

```bash
curl https://claude.googleapis.com/v1/projects/$ANTHROPIC_GOOGLE_CLOUD_PROJECT/locations/global/workspaces/$ANTHROPIC_GOOGLE_CLOUD_WORKSPACE_ID/invoke/v1/files \
    -H 'Content-Type: multipart/form-data' \
    -H 'anthropic-version: 2026-10-21' \
    -H "Authorization: Bearer $(gcloud auth application-default print-access-token)" \
    -F 'file=@/path/to/file'
```

## Example (Microsoft Foundry)

```bash
curl https://$ANTHROPIC_FOUNDRY_RESOURCE.services.ai.azure.com/anthropic/v1/files \
    -H 'Content-Type: multipart/form-data' \
    -H 'anthropic-version: 2026-10-21' \
    -H "api-key: $ANTHROPIC_FOUNDRY_API_KEY" \
    -F 'file=@/path/to/file'
```